# Connect Amplitude
Source: https://claude.com/docs/claude-tag/admins/connections/amplitude

Connect Amplitude to Claude Tag with a project API key and secret key, or by signing in with Amplitude, so Claude can answer product-analytics questions.

Connecting Amplitude lets Claude answer product-analytics questions, such as funnel and retention numbers, event segmentation, a user's recent activity, and cohort sizes, in any channel where the connector is on. Claude connects with its own credential, not a person's.

You can connect with a project API key and secret key, which you can limit to read requests, or by signing in as an Amplitude user, which gives Claude Amplitude's MCP tools for creating and editing content as well as reading it.

For the API key route, pair the connector with a plugin that covers Amplitude so Claude knows how to call the REST API. Add the plugin on the [**Skills and plugins**](https://claude.ai/admin-settings/claude-tag?access=plugins) tab. A member's own Amplitude connector on claude.ai is separate from this connector and applies in one-to-one DMs. Claude can also [use that connector in a channel](/docs/claude-tag/concepts/personal-connectors) for that member's own tasks, after the member allows it.

## Choose an API key or Amplitude sign-in

When you select **Amplitude** in the **Add a connector** dialog, the dialog shows two routes under **How Claude authenticates**: **Paste an API key**, selected to start, and **Sign in to Amplitude as Claude**. Select a route and click **Continue to Amplitude** to open the connect form for that route.

| Route | What Claude can do | Amplitude data center | What you need |
| :- | :- | :- | :- |
| **API key and secret key** (**Paste an API key**) | Run analytics queries, such as event segmentation, funnels, and retention, through Amplitude's [Dashboard REST API](https://amplitude.com/docs/apis/analytics/dashboard-rest). The setup steps restrict the key pair to read requests. | US or EU | A project API key and a secret key generated for this connector |
| **Amplitude sign-in** (**Sign in to Amplitude as Claude**) | Work with charts, dashboards, cohorts, and experiments through Amplitude's MCP tools, which can create and edit content as well as read it. Claude acts in Amplitude with the signed-in user's roles and project access. | US | A dedicated Amplitude user to sign in as |

Use the API key route when Claude should be limited to read requests. Also use the API key route when Amplitude hosts your organization's data in its EU data center (you sign in to Amplitude at `app.eu.amplitude.com` rather than `app.amplitude.com`), because the **Sign in to Amplitude as Claude** option connects to the MCP server for Amplitude's US data center, `https://mcp.amplitude.com/mcp`. Choose Amplitude sign-in when Claude should also build or change content in Amplitude, such as creating a chart or updating a dashboard.

With either route, Claude can use the connector in every channel where it's on. The form says the sign-in option uses Amplitude's MCP connector because Claude reaches Amplitude through Amplitude's hosted MCP server. The result is still a connector Claude holds for your organization, not a personal claude.ai connector.

## Get the API key and secret key from Amplitude

The API key route uses two keys from one Amplitude project: the project's API key and a secret key. The connector sends them with HTTP Basic authentication, the API key as the username and the secret key as the password. Keys belong to a single project, so each credential reaches one project's data, and an organization with several Amplitude projects needs a key pair and a credential for each.

You need the Manager or Admin role in Amplitude to generate keys. Generate a secret key dedicated to this connector and give it a name that identifies Claude, so you can rotate or revoke it without affecting the keys your other tools use. Amplitude shows the secret key's value only once and can't display it again, so copy it as soon as it appears; if you lose it, generate a new secret key.

An Amplitude key pair has no read-only option, and the same pair can also call Amplitude's write and user-deletion endpoints. In the next section you restrict the credential to `GET` requests, so the key pair authenticates read requests only. Read access still covers everything those APIs return for the project, including raw event export and individual users' event streams, so turn the connector on only in channels whose members may see that data.

Amplitude's own guide for creating the keys is at [amplitude.com](https://amplitude.com/docs/admin/account-management/manage-your-api-keys-and-secret-keys).

## Add the connector with an API key

A saved credential works with every HTTP method wherever the connector is on, and the first Amplitude credential added on the **Claude's connectors** tab is on in every workspace and channel as soon as you save it. To restrict the key pair before any channel can use it, add Amplitude to a new bundle, which applies nowhere until you add places to it.

**1. Create a bundle for Amplitude**

Go to [**Organization settings > Claude Tag > Bundles**](https://claude.ai/admin-settings/claude-tag?access=presets), click **Add**, enter a name such as `Amplitude`, and click **Create**. The bundle's page opens.

**2. Open the Amplitude form**

Under **What's in it**, click **Add**, select **Connector**, and select **Amplitude**. Leave **Paste an API key** selected and click **Continue to Amplitude**. The connect form opens.

**3. Enter the key pair**

With **Use an API token** selected, fill in these fields.

| Field | Value |
| :- | :- |
| Claude's API key | The project's API key from Amplitude |
| Claude's secret key | The secret key you generated for this connector |
| Allowed websites | `amplitude.com` (preset) |

If Amplitude hosts your organization's data in its EU data center (you sign in to Amplitude at `app.eu.amplitude.com` rather than `app.amplitude.com`), replace the host with `analytics.eu.amplitude.com`.

Click **Connect** to save the connector.

**4. Restrict the credential to read requests**

The credential is created with the `/api/` path prefix, which covers Amplitude's REST APIs and keeps the key pair off the rest of `amplitude.com`. Add the method restriction yourself: under **What's in it**, open the menu on the Amplitude row and click **Edit**. In the **Edit connection** dialog, clear **All methods** under **Methods**, select `GET`, and click **Save**.

With the restriction in place, the Agent Proxy attaches the key pair only to `GET` requests under `/api/`. A request outside that restriction, such as a write or a user-deletion call, doesn't match the credential. Agent Proxy never attaches the key pair to it, so the request can't authenticate to Amplitude.

**5. Choose where the bundle applies**

Under **Where it applies**, click **Add place**, choose a workspace or channel under **Where**, and click **Add**. The bundle applies there and in every channel beneath it. Click **Save changes** to save the places.

Amplitude rate-limits these APIs per project, with a cap on concurrent requests and an hourly budget in which queries that span more days or segments cost more. Claude's queries draw on the same budget as your project's other API clients. If Claude reports that Amplitude returned a rate-limit error (HTTP 429), narrow the date range, drop a group-by, or ask again later. Amplitude's [Dashboard REST API documentation](https://amplitude.com/docs/apis/analytics/dashboard-rest) lists the current limits.

The Agent Proxy injects the credential at the network boundary, outside the sandbox. See [how Agent Proxy works](/docs/claude-tag/concepts/agent-identity#agent-proxy).

## Add the connector with Amplitude sign-in

> [!WARNING]
>
> Sign in as a dedicated Amplitude user created for this connector (for example, `claude@yourcompany.example.com`), not with your own account. Anyone in a channel where the connector is on can ask Claude to use it, so everything that user can reach in Amplitude is available to every member of those channels. Because Amplitude's MCP tools can create and edit charts, dashboards, and cohorts as well as read them, give the user the most limited role that covers what the channels need in each project, such as Viewer. A dedicated user also limits Claude to the projects you add that user to and keeps Claude's activity in Amplitude traceable to one account.

This route connects to the MCP server for Amplitude's US data center. If you sign in to Amplitude at `app.eu.amplitude.com`, Amplitude hosts your organization's data in its EU data center, so use the [API key route](#add-the-connector-with-an-api-key) instead.

**1. Open the Amplitude form**

Go to [**Organization settings > Claude Tag > Claude's connectors**](https://claude.ai/admin-settings/claude-tag?access=connectors), click **Add**, and select **Amplitude**. Select **Sign in to Amplitude as Claude** and click **Continue to Amplitude**. The connect form opens.

**2. Sign in as the dedicated user**

The **Sign in to Amplitude as Claude** option shows the MCP server the sign-in grants access to, `https://mcp.amplitude.com/mcp`, and the form sets the connector's allowed host to that server for you.

The first credential you add for a service from the **Claude's connectors** tab is on in every workspace and channel as soon as you save it. To give it narrower reach, see [where a new connector applies](/docs/claude-tag/admins/add-connections#add-a-connection) before you sign in.

Click **Sign in with Amplitude** at the bottom of the form. A sign-in window opens. If your browser blocks pop-ups, allow them for claude.ai and click **Sign in with Amplitude** again. Sign in to Amplitude as the dedicated user and approve access. When the sign-in completes and the window closes, the connector is saved and Amplitude's connector page opens, with the new credential marked **New**.

Amplitude decides what the signed-in user can read and change, and that user's roles and project access apply to every request Claude makes through this connector. The `GET` restriction described for the API key route applies only to that route's key pair. If the sign-in succeeds but Claude reports that Amplitude denied a request, check the dedicated user's role and project access in Amplitude. See [Amplitude MCP](https://amplitude.com/docs/amplitude-ai/amplitude-mcp) for what Amplitude's MCP server can do.

## Verify the connection

In a channel where the connector is on, in a new thread:

```text wrap theme={null}
@Claude can you reach Amplitude? List a few of our event types.
```

With either route, Claude replies with event types from Amplitude once the connector is live. New threads pick up the connector on their own; in an existing thread, ask Claude to use Amplitude by name.

## Related resources

* [Answer data questions](/docs/claude-tag/users/use-cases/answer-data-questions): the question-to-chart pattern in a Slack thread, shown there with a data warehouse
* [Give Claude access](/docs/claude-tag/admins/add-connections): the full credential-type and allowed-hosts reference
* [Connect a custom service](/docs/claude-tag/admins/connections/custom): for Amplitude APIs the **Amplitude** entry doesn't cover, such as the User Profile API, which lives on `profile-api.amplitude.com` and authenticates with a different header
* Amplitude's [API authentication](https://amplitude.com/docs/apis/authentication), [API key and secret key management](https://amplitude.com/docs/admin/account-management/manage-your-api-keys-and-secret-keys), and [Amplitude MCP](https://amplitude.com/docs/amplitude-ai/amplitude-mcp) documentation