# Connect Asana
Source: https://claude.com/docs/claude-tag/admins/connections/asana

Connect Asana to Claude Tag so it can file tasks and read project status. Covers the dedicated account to create, the token fields, and the URL to allow.

Connecting Asana lets Claude file tasks and pull project status in any channel where the connector is on. Claude connects with its own credential, not a person's.

Pair this connector with the Asana plugin from Anthropic's plugin marketplace so Claude knows how to call the API. This connector calls Asana's HTTP API. It isn't an MCP server or a member's personal claude.ai connector.

## Create the credential in Asana

On every Asana plan, create the personal access token from a dedicated Asana seat for Claude, and give that seat access to only the projects and teams Claude needs. Per Asana's guidance, avoid service account tokens, which carry organization-wide access.

Asana's own guide for creating the credential is at [developers.asana.com](https://developers.asana.com/docs/personal-access-token).

## Add the connector

Go to [**Organization settings > Claude Tag > Claude's connectors**](https://claude.ai/admin-settings/claude-tag?access=connectors), click **Add**, and select **Asana**. Fill in these fields in the connect form.

| Field | Value |
| :- | :- |
| Claude's personal access token | The personal access token from Asana |
| Allowed websites | `app.asana.com` (preset) |

If the connect form offers to include the Asana plugin, leave that box selected; otherwise add the plugin on the [**Skills and plugins**](https://claude.ai/admin-settings/claude-tag?access=plugins) tab. The first credential you add for a service from the **Claude's connectors** tab is on in every workspace and channel as soon as you save it. To give it narrower reach, see [where a new connector applies](/docs/claude-tag/admins/add-connections#add-a-connection) before you save the connector. Click **Connect** to save the connector.

The Agent Proxy injects the credential at the network boundary, outside the sandbox. See [how Agent Proxy works](/docs/claude-tag/concepts/agent-identity#agent-proxy).

## Verify the connection

In a channel where the connector is on, in a new thread:

```text wrap theme={null}
@Claude what can you access from this channel?
```

Asana appears in the list once the connector is live. New threads pick up the connector on their own; in an existing thread, ask Claude to use the service by name.

## Related resources

* [What this connection adds](/docs/claude-tag/users/use-cases/track-projects): the issue tracking use cases
* [Give Claude access](/docs/claude-tag/admins/add-connections): the full credential-type and allowed-hosts reference