# Connect Jira and Confluence
Source: https://claude.com/docs/claude-tag/admins/connections/atlassian

Connect Atlassian Cloud to Claude Tag so it can read and update Jira issues and search Confluence pages.

Connecting Atlassian Cloud lets Claude read and search Confluence pages and read, comment on, and update Jira issues in any channel where the connector is on. One credential covers both products on the same Atlassian site.

This connector calls the Jira and Confluence HTTP APIs. It isn't an MCP server or a member's personal claude.ai connector. Pair it with plugins that cover Jira and Confluence so Claude knows how to call the API. Add them on the [**Skills and plugins**](https://claude.ai/admin-settings/claude-tag?access=plugins) tab.

## Create the credential in Atlassian

Create a dedicated Atlassian account for Claude (for example `claude@yourcompany.example.com`) and add it to the Jira projects and Confluence spaces it should reach. The connector can read whatever this account can read, so a dedicated account keeps Claude's reach to exactly what you grant it.

Sign in as that account and create an API token at [id.atlassian.com/manage-profile/security/api-tokens](https://id.atlassian.com/manage-profile/security/api-tokens). Atlassian shows the token once; store it somewhere you can retrieve it. Atlassian API tokens expire, with a maximum lifetime of one year, so plan to create a new token and rotate the connector's credential before the old one lapses.

> [!NOTE]
>
> Create the API token without scopes. Atlassian accepts tokens with scopes, including service account tokens, only at its `api.atlassian.com` gateway, not at your site's hostname, so the **Jira & Confluence** entry can't use them.

If your organization requires tokens with scopes, see [Connect a token with scopes through the Atlassian gateway](#connect-a-token-with-scopes-through-the-atlassian-gateway).

## Add the connector

Go to [**Organization settings > Claude Tag > Claude's connectors**](https://claude.ai/admin-settings/claude-tag?access=connectors), click **Add**, and select **Jira & Confluence**. Leave **Paste an API key** selected and click **Continue to Jira & Confluence**.

In the connect form, with **Use an API token** selected, enter the dedicated account's email address, the API token from Atlassian, and your own site's hostname, such as `your-domain.atlassian.net`. Claude sends the token only to that site. The first credential you add for a service from the **Claude's connectors** tab is on in every workspace and channel as soon as you save it. To give it narrower reach, see [where a new connector applies](/docs/claude-tag/admins/add-connections#add-a-connection) before you save the connector. Click **Connect** to save the connector.

The Agent Proxy injects the credential at the network boundary, outside the sandbox. See [how Agent Proxy works](/docs/claude-tag/concepts/agent-identity#agent-proxy).

> [!NOTE]
>
> Atlassian Data Center (self-hosted) isn't covered by the **Jira & Confluence** entry because it authenticates with a personal access token sent as a Bearer header. Add a Data Center instance as a [custom connector](/docs/claude-tag/admins/connections/custom) with the **Bearer** credential type and your instance's hostname under **Allowed websites**. In an Anthropic-hosted environment, the instance must be reachable from the public internet.

## Connect a token with scopes through the Atlassian gateway

If your organization requires tokens with scopes, connect through the gateway instead of the **Jira & Confluence** entry. Add the gateway connector inside a new bundle. A new bundle applies nowhere until you add places to it, so no channel can use the token until you choose where it applies.

**1. Create a bundle for the gateway**

Go to [**Organization settings > Claude Tag > Bundles**](https://claude.ai/admin-settings/claude-tag?access=presets), click **Add**, enter a name such as `Atlassian gateway`, and click **Create**. The bundle's page opens.

**2. Add the gateway connector**

Under **What's in it**, click **Add**, select **Connector**, and select **Custom connector**. In the [custom connector](/docs/claude-tag/admins/connections/custom) form, enter a **Name**, choose the **Basic** credential type, enter the dedicated account's email as the **Username** and the API token as the **Password**, and enter `api.atlassian.com` under **Allowed websites**.

Under **Path prefixes**, add `/ex/jira/<cloud-id>/` and `/ex/confluence/<cloud-id>/`, using the same cloud ID in both, in lowercase. Find your cloud ID at `https://<your-site>.atlassian.net/_edge/tenant_info`. The cloud ID in a gateway request's path chooses which Atlassian site the request reaches, so a connector on this host can't be saved without path prefixes for one site, even though the form marks the field optional. Click **Connect** to save the connector.

**3. Choose where the bundle applies**

Under **Where it applies**, click **Add place**, choose a workspace or channel under **Where**, and click **Add**. Click **Save changes** to save the places.

Atlassian documents [tokens with scopes](https://support.atlassian.com/atlassian-account/docs/manage-api-tokens-for-your-atlassian-account/), [service account tokens](https://support.atlassian.com/user-management/docs/manage-api-tokens-for-service-accounts/), and [how to find your site's cloud ID](https://support.atlassian.com/jira/kb/retrieve-my-atlassian-sites-cloud-id/).

## Verify the connection

In a channel where the connector is on, in a new thread, ask Claude to fetch one issue or page by key or URL. The call lands under the dedicated account in Atlassian's audit log.

```text wrap theme={null}
@Claude can you read PROJ-123 from Jira?
```

New threads pick up the connector on their own; in an existing thread, ask Claude to use the service by name.

## Related resources

* [Custom connector](/docs/claude-tag/admins/connections/custom): for a setup the **Jira & Confluence** entry doesn't cover, such as a self-hosted Data Center instance
* [Give Claude access](/docs/claude-tag/admins/add-connections): the full connection model and how to scope a dedicated account