# Connect BigQuery
Source: https://claude.com/docs/claude-tag/admins/connections/bigquery

Connect BigQuery to Claude Tag so it can run read-only queries on your datasets, using a GCP service-account key.

Connecting BigQuery lets Claude run queries against your datasets in any channel where the connector is on. Claude connects with its own credential, not a person's.

This connector calls BigQuery's HTTP API, and it's separate from members' personal claude.ai connectors. Pair it with a plugin that covers BigQuery so Claude knows how to form and run queries; without one, Claude can reach the API but has to work out the request shape on its own. Add the plugin on the [**Skills and plugins**](https://claude.ai/admin-settings/claude-tag?access=plugins) tab.

## Create the credential in Google Cloud

Create a dedicated service account for the agent in the Google Cloud project that holds your BigQuery data, then create a JSON key for it. Google's guides cover [creating a service account](https://cloud.google.com/iam/docs/service-accounts-create) and [creating a service account key](https://cloud.google.com/iam/docs/keys-create-delete).

## Grant access to specific datasets

You scope what Claude can read on the Google Cloud side, through the service account's role grants. The connector itself has no dataset setting. Grant the service account two roles:

* **BigQuery Data Viewer** (`roles/bigquery.dataViewer`) on each dataset Claude should query. Grant it on the specific datasets, not on the project, so Claude can read only those datasets.
* **BigQuery Job User** (`roles/bigquery.jobUser`) on the project, so the service account can run query jobs.

Together the two grants let Claude run read-only queries against those datasets. To widen or narrow access later, edit the dataset grants in Google Cloud; the connector needs no change.

## Add the connector

Go to [**Organization settings > Claude Tag > Claude's connectors**](https://claude.ai/admin-settings/claude-tag?access=connectors), click **Add**, and select **BigQuery**. The first credential you add for a service from the **Claude's connectors** tab is on in every workspace and channel as soon as you save it. To give it narrower reach, see [where a new connector applies](/docs/claude-tag/admins/add-connections#add-a-connection) before you save the connector. In the connect form, paste the whole JSON key file from Google Cloud Console into **Claude's service account key (JSON)**, then click **Connect** to save the connector.

The access tokens Claude gets from this key carry only Google's `cloud-platform.read-only` scope, so Google refuses BigQuery API calls that create or delete tables or run load jobs. Queries still run with whatever the service account's roles allow, so the [dataset roles](#grant-access-to-specific-datasets) decide what a query can reach.

Agent Proxy exchanges the service-account key for an access token and injects it at the network boundary; the model and the sandbox are not given the key. See [how Agent Proxy works](/docs/claude-tag/concepts/agent-identity#agent-proxy).

## Verify the connection

In a channel where the connector is on, in a new thread:

```text wrap theme={null}
@Claude what can you access from this channel?
```

BigQuery appears in the list once the connector is live. New threads pick up the connector on their own; in an existing thread, ask Claude to use the service by name.

Then confirm a query runs against a dataset you granted:

```text wrap theme={null}
@Claude how many rows are in <dataset>.<table>?
```

## Allow the connection through a VPC Service Controls perimeter

If the Google Cloud project that holds your BigQuery data is inside a [VPC Service Controls](https://cloud.google.com/vpc-service-controls/docs/overview) perimeter, Claude's queries fail with `Request is prohibited by organization's policy` and a `vpcServiceControlsUniqueIdentifier` in the error details. To let them through, add an ingress rule that admits the [service account you created for Claude](#create-the-credential-in-google-cloud).

If you allowlist [Anthropic's published egress IP range](/docs/claude-tag/admins/network-requirements) in an access level, Claude's queries still fail, because they reach your perimeter from inside Google Cloud rather than from that range. The source your perimeter sees is a Google Cloud project that Anthropic owns and can change without notice, so don't admit that project by its number.

Add an [ingress rule](https://cloud.google.com/vpc-service-controls/docs/ingress-egress-rules) to the perimeter with these settings:

* For the identity, admit the service account you created for Claude.
* For the source, allow any source (an access level of `*`).
* For the target, allow the BigQuery API (`bigquery.googleapis.com`) on the project inside the perimeter.

To confirm the rule works, ask Claude to run the query that failed. The query returns results.

### What the VPC Service Controls ingress rule allows

The ingress rule lets requests authenticated as the service account you created for Claude cross the perimeter, and only to reach BigQuery in the project the rule names. It doesn't give the service account access to any data. The [dataset roles you granted](#grant-access-to-specific-datasets) still decide which datasets Claude can read, so keep those grants narrow.

Once the connection works, delete the key file that Google Cloud downloaded to your machine when you created the key. With this rule in place, the perimeter doesn't stop a leaked key for this service account, because a request authenticated with any of the account's valid keys passes the rule from any source. [Agent Proxy](/docs/claude-tag/concepts/agent-identity#agent-proxy) holds the key you uploaded and Claude never sees it. To limit that risk further, don't create more keys for the service account.

## Related resources

* [What this connection adds](/docs/claude-tag/users/use-cases/answer-data-questions): warehouse questions answered with charts in the thread
* [Give Claude access](/docs/claude-tag/admins/add-connections): the full credential-type and allowed-hosts reference