# Connect a service that isn't in the list
Source: https://claude.com/docs/claude-tag/admins/connections/custom

Connect a tool that isn't in Claude Tag's connector list. Covers credential types, what each form field means, and how to add a custom MCP server.

For a service that isn't in the **Add a connector** list, add a custom connector. This works for any service with an HTTP API. The [BigQuery](/docs/claude-tag/admins/connections/bigquery) guide is a worked example.

To open the form, go to [**Organization settings > Claude Tag**](https://claude.ai/admin-settings/claude-tag). Under **Claude's access**, select the **Claude's connectors** tab, click **Add**, and select **Custom connector** at the bottom of the list. A connector added there for a host that isn't on the **Claude's connectors** tab yet is on in every workspace and channel once you save it. For a host already listed under **Custom hosts**, the new credential starts off everywhere until you choose where it applies. For narrower reach:

* **Some channels**: [restrict it on its page](/docs/claude-tag/admins/add-connections#restrict-a-connector-to-some-channels).
* **One workspace or channel**: on that place's page, click **Add** under **Claude's access**, select **Connector**, select **Custom connector** under **Connect new** on the **Connectors** tab, and click **Continue**. See [Connect a service for one workspace or channel](/docs/claude-tag/admins/add-connections#connect-a-service-for-one-workspace-or-channel).
* **The places a bundle applies**: add it to the [bundle](/docs/claude-tag/admins/add-connections#create-a-bundle). Open the bundle's page, and under **What's in it** click **Add**, choose **Connector**, and select **Custom connector**.

## Add a custom HTTP API

### What you need from the service

* A service-account credential (an API key, token, or OAuth client), not your personal login
* The API host (for example `api.example.com`)
* How the API authenticates (which header or flow it expects)

See [Create a dedicated account per service](/docs/claude-tag/admins/add-connections#create-a-dedicated-account-per-service) for the service-account patterns.

### Fill out the custom connector form

| Field | What to enter |
| :- | :- |
| **Name** | A label for this connector (for example "Internal billing API") |
| **Credential type** | Pick the type that matches how the API authenticates; see [Credential types](#credential-types) |
| **Allowed websites** | The API's host (for example `api.example.com`). A wildcard is allowed as the leftmost label. You can't enter `*` alone here; a credential is always limited to specific hosts (see [Allow all hosts](/docs/claude-tag/admins/add-connections#allow-all-hosts)). The credential is sent only to hosts you list here. |
| **Path prefixes** (optional) | Restrict the credential to specific URL paths under the host. Required for `api.atlassian.com`; see [Connect a token with scopes through the Atlassian gateway](/docs/claude-tag/admins/connections/atlassian#connect-a-token-with-scopes-through-the-atlassian-gateway). For the MCP Connector type, shown only when the provider you pick doesn't fix its own hosts and paths. |
| **Custom headers** | Any extra headers the API requires beyond the credential. Shown only for the Bearer credential type. |

After saving, where the credential has an allow rule, you can narrow it by HTTP method and path from its **Edit connection** dialog, opened from **Edit** in the credential's row menu on the connector's page; see [Restrict by path or method](/docs/claude-tag/admins/add-connections#restrict-by-path-or-method). To narrow a credential before any channel can use it, add the connector to a new [bundle](/docs/claude-tag/admins/add-connections#create-a-bundle), select **Edit** from the menu on its row under **What's in it**, and add the bundle's places last.

### Credential types

| Type | Use for |
| :- | :- |
| **Bearer** | An API key or token sent as `Authorization: Bearer <token>`. Most SaaS REST APIs. |
| **Basic** | HTTP Basic authentication (`Authorization: Basic <base64(user:password)>`) |
| **Body parameter** | A token the API expects in the request body or query string instead of a header |
| **AWS SigV4** | AWS service APIs on `amazonaws.com` endpoints that require Signature Version 4 signing |
| **GCP access token (with Service Account Key)** | Google Cloud APIs; the proxy exchanges the SA key for an access token. If the connector covers Cloud Storage, [signed URLs and downloads of large Go modules can fail](/docs/claude-tag/admins/federated-access/limits#cloud-storage-requests-and-tools). |
| **GCP IAP (with Service Account Key)** | Google Cloud services behind Identity-Aware Proxy |
| **OAuth 2.0 JWT bearer** | APIs that accept a JWT signed with your private key in exchange for an access token (DocuSign, for example) |
| **OAuth 2.0 client credentials** | Machine-to-machine OAuth with a client ID and secret |
| **MCP Connector** | OAuth sign-in to one of the providers in the picker or to a [remote MCP connector](/docs/connectors/custom/add-unlisted) your organization has added on claude.ai. Sign in once as an admin; the agent acts as that account. For a remote MCP connector, you can send [fixed headers](#connect-an-mcp-server-with-a-sign-in-or-fixed-headers) instead of signing in. The **MCP Connector** type can't connect other OAuth APIs. |

> [!NOTE]
>
> The **MCP Connector** type connects Claude to a connector from your organization's connector library. If you register a new connector from this form with **Add custom connector…**, that connector is added to the library on the **Connectors** page at [`claude.ai/admin-settings/connectors`](https://claude.ai/admin-settings/connectors), not only to Claude Tag. Removing the Claude Tag connector later leaves the library entry in place.

For GitHub repositories, use the Claude GitHub App at [Configure GitHub access](/docs/claude-tag/admins/configure-github) rather than a credential from this table.

If you're unsure which type, check the service's API authentication docs for which header or flow it expects.

### AWS SigV4

Use the **AWS SigV4** credential type for AWS service APIs such as S3, Lambda, and DynamoDB. Agent Proxy reads the AWS service and signing region from the hostname and signs each outbound request with the credential at the boundary, so neither the model nor the sandbox holds the keys.

Agent Proxy signs requests to hostnames in these forms:

* `service.region.amazonaws.com`
* S3 virtual-hosted-style endpoints, for example `my-bucket.s3.us-east-1.amazonaws.com`
* Service hostnames with extra parts before the service name, as long as the region is the last part before `amazonaws.com`, for example the Amazon ECR API host `api.ecr.us-east-1.amazonaws.com` or the host of an API Gateway invoke URL, `abc123.execute-api.us-east-1.amazonaws.com`
* Hosts with no region for S3 and for a fixed set of services that includes IAM, STS, Route 53, CloudFront, and Organizations, for example `iam.amazonaws.com` or `sts.amazonaws.com`

Requests to other hostnames fail before reaching AWS. Agent Proxy can't sign a request to a hostname with no region for any other service, such as `ec2.amazonaws.com`, or to a hostname with the region before the service name, such as an OpenSearch domain endpoint (`my-domain.us-east-1.es.amazonaws.com`). It also can't sign requests to an API Gateway custom domain or to a non-AWS API that uses Signature Version 4.

| Field | Value |
| :- | :- |
| Access key ID | The IAM user or role access key, for example `AKIAIOSFODNN7EXAMPLE` |
| Secret access key | The matching secret access key |
| Session token | Optional. Only needed for temporary credentials from AWS STS. |
| Allowed websites | The AWS service endpoint host, for example `s3.us-east-1.amazonaws.com` or `lambda.us-east-1.amazonaws.com` |

Use long-lived credentials from a dedicated IAM user where you can. Temporary STS credentials work but expire on their own schedule, and the connector stops working when they do; you re-enter all three values to rotate.

Claude can call the endpoint with `curl`, an AWS SDK, or the AWS CLI. The sandbox holds no real AWS credentials, so a CLI or SDK signs the request with placeholder values; Agent Proxy strips that signature and re-signs with the stored credential before the request leaves for AWS. If a request comes back with HTTP 502 and a reason that begins `injection failed ("<connection name>")`, Agent Proxy couldn't sign it. The troubleshooting entry [An AWS request fails after a successful sign-in](/docs/claude-tag/admins/federated-access/troubleshooting#an-aws-request-fails-after-a-successful-sign-in) lists each cause the reason text names and its fix; the causes and fixes are the same for a connector that stores an access key.

The limits on [Amazon ECR and AWS CodeArtifact](/docs/claude-tag/admins/federated-access/limits#aws-requests-and-tools) and on [object names](/docs/claude-tag/admins/federated-access/limits#object-names-that-agent-proxy-changes) also apply to a stored access key.

#### When AWS returns `SignatureDoesNotMatch`

A `SignatureDoesNotMatch` response from AWS means the request AWS received doesn't match the one Agent Proxy signed.

| Check | What to do |
| :- | :- |
| The access key ID and secret access key belong to the same IAM identity | Re-enter the access key ID, secret access key, and session token together. The form is write-only, so a partial update can leave them mismatched. |
| No proxy or gateway of your own sits between Anthropic and AWS | A second proxy that adds, strips, or reorders headers, or that re-signs the request, invalidates the signature Agent Proxy attached. Point **Allowed websites** at the AWS endpoint directly. |

A dropped or expired session token is a different failure: AWS rejects it with a token error such as `InvalidClientTokenId`, not `SignatureDoesNotMatch`. Rotate all three fields.

### OAuth 2.0 JWT bearer

Use the **OAuth 2.0 JWT bearer** credential type for APIs that exchange a JWT signed with your private key for an access token. The [Salesforce guide](/docs/claude-tag/admins/connections/salesforce) is a worked example.

The **Private key (PEM)** field takes a PEM-encoded RSA private key without a passphrase, the format that begins with `-----BEGIN PRIVATE KEY-----` or `-----BEGIN RSA PRIVATE KEY-----`. Identity providers such as Okta export the key as a JWK (a JSON object) by default; convert a JWK to PEM before pasting it. The form doesn't check the key's format, so a key in the wrong format fails only when you save.

### When saving fails with "Failed to create egress credential"

Saving the custom connector form can fail with the error "Failed to create egress credential. Check your inputs and try again." The message doesn't name the cause. Start by checking these values, then save again:

* **Allowed websites**: check each host you entered against the host rules in [Set allowed websites](/docs/claude-tag/admins/add-connections#set-allowed-websites).
* **The OAuth 2.0 JWT bearer private key**: the **Private key (PEM)** field for that credential type takes a PEM-encoded RSA private key without a passphrase. A JWK (a JSON object) pasted as-is, a PEM-encoded key that isn't RSA, and a key with a passphrase all fail when you save.

## Add a custom MCP server

The server must be a remote endpoint that Claude can reach at a URL over the internet. An MCP server that runs on a person's machine over stdio, including one packaged as a [desktop extension](/docs/connectors/custom/add-unlisted#install-a-local-connector-in-the-desktop-app), can't be connected, because [sessions](/docs/claude-tag/concepts/glossary#session) run in a cloud sandbox that Anthropic hosts, not on anyone's machine. Host the server as a remote endpoint first.

Choose how Claude authenticates to the server:

* **Sign in**: an admin signs in to the server once, and Claude acts as that account
* **Fixed headers**: Claude sends an API key or token in a request header, and nobody signs in
* **Plugin and credential**: a plugin declares the server, and a custom connector holds a credential of another type, such as **OAuth 2.0 client credentials**

### Connect an MCP server with a sign-in or fixed headers

The **MCP Connector** credential type connects the server without a plugin. Adding a server from the **Claude's connectors** tab turns it on in every workspace and channel unless its host is already listed there. For narrower reach, [add it to a new bundle](/docs/claude-tag/admins/add-connections#create-a-bundle) or [connect it for one workspace or channel](/docs/claude-tag/admins/add-connections#connect-a-service-for-one-workspace-or-channel). To connect the server:

**1. Choose the server**

Go to [**Organization settings > Claude Tag**](https://claude.ai/admin-settings/claude-tag). Under **Claude's access**, select the **Claude's connectors** tab and click **Add**.

* **If the server is in the list with a Custom badge**: select it. Your organization has already added it on claude.ai.
* **If it isn't**: select **Custom connector** and set **Credential type** to **MCP Connector**. Choose the server if the picker lists it. Otherwise, select **Add custom connector…**, enter the server's URL, and click **Verify connector**. This also adds the server to your organization's **Connectors** page. If **Register anyway** appears, check the URL before you click it.

If you don't see **Add custom connector…**, ask an Owner to [add the server for your organization](/docs/connectors/custom/add-unlisted#add-the-connector-for-the-organization).

**2. Sign in or enter the headers**

* **To sign in**: on the **Sign in** tab, click the sign-in button and sign in with an account made for Claude, such as a service account. The account needs access to the MCP server, not to Claude. Finish the sign-in in the browser where you started it.
* **To use fixed headers**: select **Fixed headers** and enter the header, using a key or token from an account made for Claude. If Claude detects that the server needs no sign-in, the tab is called **No sign-in**, and the header goes under **Additional headers (optional)**. For a bearer token, enter `Authorization` as the header name, `Bearer` as the prefix, and the token itself in the last field. Click **Connect**.

Claude can use the server's tools in new threads wherever the connector applies. If you used fixed headers and the key or token expires, replace the value yourself.

### Connect an MCP server with a plugin and a credential

Use a plugin when the server needs a credential type other than a sign-in or fixed headers. To connect the server with a plugin:

**1. Add a plugin that declares the MCP server**

Add a plugin whose `.mcp.json` points at the server URL, from your organization's library or your [skills repository](/docs/claude-tag/admins/skills-repo), wherever the server should be available; see [Attach plugins](/docs/claude-tag/admins/add-connections#attach-plugins). The plugin tells Claude the server exists and how to call it.

**2. Add a credential for the server's host**

Add a custom connector for the MCP server's host (for example, **OAuth 2.0 client credentials** with **Allowed websites** set to `your-mcp-host.example.com`), where the plugin applies. This lets the call leave the sandbox with auth attached.

The plugin's `.mcp.json` is loaded because it's part of an attached plugin; an `.mcp.json` checked into a repository Claude clones is not loaded.

## Verify the custom connector

In a channel where the connector applies, in a new thread, ask Claude to make a small read against the API:

```text wrap theme={null}
@Claude can you reach api.example.com? Try a GET on /health.
```

Check the service's own audit log to confirm the call landed under your service account. New threads pick up the connector on their own.

If Claude reports that it can't use the credential, open the connector from the **Claude's connectors** tab, where custom connectors are listed under **Custom hosts**. In its **Access from** table, **Not enabled** means no allow rule sends the credential yet; click **Enable** and confirm. A credential a teammate submitted through a setup link waits on the **Requests** tab of [**Notifications** or **Home**](https://claude.ai/admin-settings/notifications?tab=requests) in admin settings as **Approval needed**; click **Review**, then **Approve**. See [Verify the connector saved](/docs/claude-tag/admins/add-connections#verify-the-connector-saved).

## Related resources

* [Give Claude access](/docs/claude-tag/admins/add-connections): the full connector model
* [Allow a host without a credential](/docs/claude-tag/admins/add-connections#allow-a-host-without-a-credential): for public APIs that need no auth
* [Allow all hosts](/docs/claude-tag/admins/add-connections#allow-all-hosts): the egress option that lets Claude reach any public host through Agent Proxy without a credential