# Connect Datadog
Source: https://claude.com/docs/claude-tag/admins/connections/datadog

Connect Datadog to Claude Tag so it can query metrics, logs, and monitors. Covers the dedicated account to create, the API key fields, and the URL to allow.

Connecting Datadog lets Claude query metrics, logs, and monitors during debugging in any channel where the connector is on. Claude connects with its own credential, not a person's.

Pair this connector with the Datadog plugin from Anthropic's plugin marketplace so Claude knows how to call the API. This connector calls Datadog's HTTP API. It isn't an MCP server or a member's personal claude.ai connector.

## Create the credential in Datadog

Create an API key under a service account in Datadog. Also create an Application key under the same service account. The Application key carries the read scopes, so restrict it to read-only roles. The form doesn't require the Application key, but reading metrics, monitors, and dashboards does.

Datadog's own guide for creating the credential is at [docs.datadoghq.com](https://docs.datadoghq.com/account_management/api-app-keys/).

## Add the connector

Go to [**Organization settings > Claude Tag > Claude's connectors**](https://claude.ai/admin-settings/claude-tag?access=connectors), click **Add**, and select the Datadog entry for your Datadog account's site. Datadog has a separate API host per site, and a key only works against its own.

| Entry | Site and API host |
| :- | :- |
| **Datadog** | US1, `api.datadoghq.com`, Datadog's default site |
| **Datadog (US3)** | US3, `api.us3.datadoghq.com` |
| **Datadog (US5)** | US5, `api.us5.datadoghq.com` |
| **Datadog (EU)** | EU, `api.datadoghq.eu` |
| **Datadog (AP1)** | AP1, `api.ap1.datadoghq.com` |
| **Datadog (AP2)** | AP2, `api.ap2.datadoghq.com` |
| **Datadog (US1-FED)** | US1-FED, `api.ddog-gov.com` |

Every entry asks for the same fields in the connect form.

| Field | Value |
| :- | :- |
| Claude's API key | The API key from Datadog |
| Claude's application key | The Application key from Datadog. Optional in the form; add it so Claude can read metrics, monitors, and dashboards |
| Allowed websites | The entry's API host (preset) |

If the connect form offers to include the Datadog plugin, leave that box selected; otherwise add the plugin on the [**Skills and plugins**](https://claude.ai/admin-settings/claude-tag?access=plugins) tab. The first credential you add for a service from the **Claude's connectors** tab is on in every workspace and channel as soon as you save it. To give it narrower reach, see [where a new connector applies](/docs/claude-tag/admins/add-connections#add-a-connection) before you save the connector. Click **Connect** to save the connector.

The connector is created with path prefixes that cover Datadog's read and query routes: metric, log, trace, and RUM queries, monitors, downtimes, dashboards, SLOs, notebooks, events, hosts, service definitions, and incident search. It doesn't cover Datadog's key, user, integration, or log-configuration management routes, so Claude can't call those through it. To narrow the connector further, for example to `GET` only, or to allow another route, go to [**Organization settings > Claude Tag > Claude's connectors**](https://claude.ai/admin-settings/claude-tag?access=connectors), click your Datadog connector, open the menu on the credential's row in the **Access from** table, and click **Edit**. See [Restrict by path or method](/docs/claude-tag/admins/add-connections#restrict-by-path-or-method).

The Agent Proxy injects the credential at the network boundary, outside the sandbox. See [how Agent Proxy works](/docs/claude-tag/concepts/agent-identity#agent-proxy).

## Verify the connection

In a channel where the connector is on, in a new thread:

```text wrap theme={null}
@Claude what can you access from this channel?
```

Datadog appears in the list once the connector is live. New threads pick up the connector on their own; in an existing thread, ask Claude to use the service by name.

## Related resources

* [What this connection adds](/docs/claude-tag/users/use-cases/watch-monitors): the monitoring use cases
* [Give Claude access](/docs/claude-tag/admins/add-connections): the full credential-type and allowed-hosts reference