# Connect GitLab
Source: https://claude.com/docs/claude-tag/admins/connections/gitlab

Connect GitLab to Claude Tag so it can read code, manage issues, comment on merge requests, and check pipelines through the GitLab API. Covers token permissions, self-managed hostnames, and how it differs from GitHub.

Connecting GitLab lets Claude read and search projects, manage issues, comment on merge requests, and check pipeline status, all through the GitLab REST API. The connector holds a single access token.

> [!TIP]
>
> This page is the credential field reference. The full setup walkthrough, including creating a dedicated GitLab service account for Claude and scoping its group access, is at [Configure GitLab access](/docs/claude-tag/admins/configure-gitlab).

If your plugin marketplace includes a GitLab plugin, pair it with this connector so Claude knows how to call the API. Add the plugin on the [**Skills and plugins**](https://claude.ai/admin-settings/claude-tag?access=plugins) tab. The connector works without it.

## Add the connector

**1. Create the token in GitLab**

A personal access token from a [dedicated service account](/docs/claude-tag/admins/configure-gitlab#create-a-dedicated-gitlab-account-for-claude) is recommended, so one identity covers every group you add it to. Project and group access tokens also work if you only need a single project or group. Grant the `api` scope for read and write, or `read_api` for read-only. The token starts with `glpat-`.

**2. Add the connector**

Go to [**Organization settings > Claude Tag > Claude's connectors**](https://claude.ai/admin-settings/claude-tag?access=connectors), click **Add**, select **GitLab**, and paste the token. For self-managed GitLab, switch to the form's **Advanced** tab and add your instance's hostname under **Allowed websites**. The first credential you add for a service from the **Claude's connectors** tab is on in every workspace and channel as soon as you save it. To give it narrower reach, see [where a new connector applies](/docs/claude-tag/admins/add-connections#add-a-connection) before you save the connector. Click **Connect** to save the connector.

**You'll see:** GitLab on the **Claude's connectors** tab, and `@Claude what can you access from this channel?` returns it in a new thread in any channel where the connector is on. New threads pick up the connector on their own; in an existing thread, ask Claude to use the service by name.

| Field | Value |
| :- | :- |
| Claude’s personal access token | The token from GitLab, starting with `glpat-`. Project and group access tokens work here too. |
| Allowed websites | `gitlab.com` (preset) |

GitLab's own guide for creating tokens is at [docs.gitlab.com](https://docs.gitlab.com/api/rest/authentication/).

## How GitLab differs from GitHub

| | GitLab | GitHub |
| :- | :- | :- |
| Auth | A service account's personal access token | The Claude GitHub App, [installed separately](/docs/claude-tag/admins/configure-github) |
| Referencing a project in a thread | Give Claude the full project URL; it reads it through the API | Typing `owner/repo` in the message auto-attaches it |
| Self-managed | Your hostname under **Advanced > Allowed websites** | [GitHub Enterprise setup](/docs/claude-tag/admins/configure-github#github-enterprise) |
| Handing back changes | Manages issues and comments on merge requests through the API | [Draft pull requests](/docs/claude-tag/users/use-cases/work-with-github) authored by the Claude GitHub App |

The connector is API-only. The token authenticates GitLab API requests, not git, so over HTTPS, cloning a private project or pushing to any project fails, even with the connector in place. To clone a repository into the session workspace, connect it through [GitHub](/docs/claude-tag/admins/configure-github) instead.

The token is auto-injected on every API request to your GitLab host, at the network boundary outside the sandbox. See [how Agent Proxy works](/docs/claude-tag/concepts/agent-identity#agent-proxy).

## Related resources

* [Configure GitHub access](/docs/claude-tag/admins/configure-github): the GitHub App path, which is different
* [Give Claude access](/docs/claude-tag/admins/add-connections): the full credential-type and allowed-hosts reference