# Connect Gong
Source: https://claude.com/docs/claude-tag/admins/connections/gong

Connect Gong to Claude Tag so it can pull call summaries and deal context. Covers the dedicated account to create, the token fields, and the URL to allow.

Connecting Gong lets Claude pull call summaries and deal context in any channel where the connector is on. Claude connects with its own credential, not a person's.

Pair this connector with the Gong plugin from Anthropic's plugin marketplace so Claude knows how to call the API. Add the plugin on the [**Skills and plugins**](https://claude.ai/admin-settings/claude-tag?access=plugins) tab. This connector calls Gong's HTTP API. It isn't an MCP server or a member's personal claude.ai connector.

## Create the credential in Gong

A Gong technical admin generates the access key and secret; the key is tied to the admin who created it, so use a dedicated admin account where possible.

The credential type is HTTP Basic; both the access key and the access key secret are required.

Gong's own guide for creating the credential is at [help.gong.io](https://help.gong.io/docs/receive-access-to-the-api).

## Add the connector

Go to [**Organization settings > Claude Tag > Claude's connectors**](https://claude.ai/admin-settings/claude-tag?access=connectors), click **Add**, and select **Gong**. Fill in these fields in the connect form.

| Field | Value |
| :- | :- |
| Claude's access key | The access key from Gong |
| Claude's access key secret | The access key secret from Gong |
| Allowed websites | `api.gong.io` (preset) |

Gong assigns each company its own API base URL, like `us-46459.api.gong.io`. Copy yours from **Company Settings > Ecosystem > API** in Gong, then switch to the connect form's **Advanced** tab and enter it under **Allowed websites**.

The first credential you add for a service from the **Claude's connectors** tab is on in every workspace and channel as soon as you save it. To give it narrower reach, see [where a new connector applies](/docs/claude-tag/admins/add-connections#add-a-connection) before you save the connector. Click **Connect** to save the connector.

The Agent Proxy injects the credential at the network boundary, outside the sandbox. See [how Agent Proxy works](/docs/claude-tag/concepts/agent-identity#agent-proxy).

## Verify the connection

In a channel where the connector is on, in a new thread:

```text wrap theme={null}
@Claude what can you access from this channel?
```

Gong appears in the list once the connector is live. New threads pick up the connector on their own; in an existing thread, ask Claude to use the service by name.

## Related resources

* [What this connection adds](/docs/claude-tag/users/use-cases/pull-deal-state): the go-to-market use cases
* [Give Claude access](/docs/claude-tag/admins/add-connections): the full credential-type and allowed-hosts reference