# Connect Google Drive, Calendar, and Gmail
Source: https://claude.com/docs/claude-tag/admins/connections/google

Connect Google Drive, Calendar, and Gmail to Claude Tag so it can read docs, sheets, events, and email. Covers OAuth setup, the service-account option, and what each grants.

Connecting Google Drive, Calendar, and Gmail lets Claude read documents, spreadsheets, calendar events, and email in any channel where the connector is on. Claude connects with its own credential, not a person's.

This connector calls Google's HTTP APIs, and it's separate from members' personal claude.ai connectors. A member's own Google connector applies in one-to-one DMs. Claude can also [use it in a channel](/docs/claude-tag/concepts/personal-connectors) for that member's own tasks, after the member allows it.

## Choose OAuth or a service account

The **Add a connector** dialog offers two routes to Google:

| Route | When to use |
| :- | :- |
| **Google sign-in** (the **Google Drive**, **Google Calendar**, or **Gmail** entry) | Fastest path. An admin signs in with a Google account that has access to the content Claude needs. |
| **GCP service-account key** (the **Custom connector** entry) | When you want a dedicated non-human identity in Google with auditable access, or need domain-wide delegation across your Workspace. |

Both routes create a credential and an allowed-websites rule for the Google hosts the connector uses.

## Add the connector with Google sign-in

> [!WARNING]
>
> Use a dedicated Google account for this connector (for example, `claude@yourcompany.example.com`), not your own. The connector is shared: anyone in a channel where it's on can ask Claude to read whatever this account can see in Drive, Calendar, and Gmail. A dedicated account starts with no access until you share the specific folders and calendars Claude needs, and keeps its activity under a separate identity in Google's audit log.

Go to [**Organization settings > Claude Tag > Claude's connectors**](https://claude.ai/admin-settings/claude-tag?access=connectors), click **Add**, and select **Google Drive**, **Google Calendar**, or **Gmail**. The connect form lists the Google hosts the connector can reach; there are no scopes to choose. The first credential you add for a service from the **Claude's connectors** tab is on in every workspace and channel as soon as you save it. To give it narrower reach, see [where a new connector applies](/docs/claude-tag/admins/add-connections#add-a-connection) before you sign in. Click **Sign in with Google Drive** (or **Sign in with Google Calendar**, or **Sign in with Gmail**), approve the Google consent screen, and the credential is saved.

The connector's reach is whatever the signed-in Google account can see. Share the relevant folders and calendars with that account in Google before testing.

## Add the connector with a service account

Go to [**Organization settings > Claude Tag > Claude's connectors**](https://claude.ai/admin-settings/claude-tag?access=connectors), click **Add**, and select **Custom connector**. Fill in these fields in the connect form.

| Field | Value |
| :- | :- |
| Name | A name for the connector, such as `Google Workspace` |
| Credential type | **GCP access token (with Service Account Key)** |
| GCP service account key (JSON) | The JSON key file from Google Cloud Console |
| Scopes (optional) | The Google API scopes to request (for example `https://www.googleapis.com/auth/drive.readonly`). If you leave the field empty, the connector requests `https://www.googleapis.com/auth/cloud-platform`. |
| Subject (optional) | A user email to impersonate via domain-wide delegation. Set this for Workspace data (Drive, Calendar, Gmail, Docs). |
| Allowed websites | `*.googleapis.com` |

The first credential you add for a service from the **Claude's connectors** tab is on in every workspace and channel as soon as you save it. To give it narrower reach, see [where a new connector applies](/docs/claude-tag/admins/add-connections#add-a-connection) before you save the connector. Click **Connect** to save the connector.

> [!NOTE]
>
> `*.googleapis.com` covers Cloud Storage too, so [signed URLs and downloads of large Go modules can fail](/docs/claude-tag/admins/federated-access/limits#cloud-storage-requests-and-tools) in channels where this connector is on. If Claude doesn't need the connector for Cloud Storage, list the Google API hosts that it does need instead.

For Google Workspace data (Drive, Calendar, Gmail, Docs), the service account needs domain-wide delegation configured in your Google Admin console. In the service account's domain-wide delegation entry, list every scope you entered in **Scopes**, or `https://www.googleapis.com/auth/cloud-platform` if you left **Scopes** empty. Google's guide is at [developers.google.com/identity/protocols/oauth2/service-account](https://developers.google.com/identity/protocols/oauth2/service-account#delegatingauthority).

Google refuses the token request when the domain-wide delegation entry is missing one of the requested scopes. Claude then reports HTTP 502 with a reason that starts with `injection failed ("<connection name>")`.

The Agent Proxy injects the credential at the network boundary, outside the sandbox. See [how Agent Proxy works](/docs/claude-tag/concepts/agent-identity#agent-proxy).

## Verify the connection

In a channel where the connector is on, in a new thread:

```text wrap theme={null}
@Claude what can you access from this channel?
```

Google Drive, Calendar, or Gmail appears in the list once the connector is live. New threads pick up the connector on their own; in an existing thread, ask Claude to use the service by name.

To confirm the connector works, ask Claude in the same thread to read something from the service, such as today's calendar events or a named document.

## Related resources

* [What this connection adds](/docs/claude-tag/users/use-cases/find-answers): grounding answers in your team's documents
* [Give Claude access](/docs/claude-tag/admins/add-connections): the full credential-type and allowed-hosts reference