# Connect HubSpot
Source: https://claude.com/docs/claude-tag/admins/connections/hubspot

Connect HubSpot to Claude Tag so it can read pipeline, deal, and contact data. Covers the dedicated account to create, the token fields, and the URL to allow.

Connecting HubSpot lets Claude pull pipeline, deal, and contact state in any channel where the connector is on. Claude connects with its own credential, not a person's.

Pair this connector with the HubSpot plugin from Anthropic's plugin marketplace so Claude knows how to call the API. This connector calls HubSpot's HTTP API. It isn't an MCP server or a member's personal claude.ai connector.

## Create the credential in HubSpot

Create a private app and select the read scopes you need (typically `crm.objects.contacts.read`, `crm.objects.companies.read`, `crm.objects.deals.read`). The private app acts as its own identity in HubSpot's audit log.

HubSpot's own guide for creating the credential is at [developers.hubspot.com](https://developers.hubspot.com/docs/apps/legacy-apps/private-apps/overview).

## Add the connector

Go to [**Organization settings > Claude Tag > Claude's connectors**](https://claude.ai/admin-settings/claude-tag?access=connectors), click **Add**, and select **HubSpot**. Fill in these fields in the connect form.

| Field | Value |
| :- | :- |
| Claude's private app token | The private app token from HubSpot |
| Allowed websites | `api.hubapi.com` (preset) |

If the connect form offers to include the HubSpot plugin, leave that box selected; otherwise add the plugin on the [**Skills and plugins**](https://claude.ai/admin-settings/claude-tag?access=plugins) tab. The first credential you add for a service from the **Claude's connectors** tab is on in every workspace and channel as soon as you save it. To give it narrower reach, see [where a new connector applies](/docs/claude-tag/admins/add-connections#add-a-connection) before you save the connector. Click **Connect** to save the connector.

The Agent Proxy injects the credential at the network boundary, outside the sandbox. See [how Agent Proxy works](/docs/claude-tag/concepts/agent-identity#agent-proxy).

## Verify the connection

In a channel where the connector is on, in a new thread:

```text wrap theme={null}
@Claude what can you access from this channel?
```

HubSpot appears in the list once the connector is live. New threads pick up the connector on their own; in an existing thread, ask Claude to use the service by name.

## Related resources

* [What this connection adds](/docs/claude-tag/users/use-cases/pull-deal-state): the go-to-market use cases
* [Give Claude access](/docs/claude-tag/admins/add-connections): the full credential-type and allowed-hosts reference