# Connect Linear
Source: https://claude.com/docs/claude-tag/admins/connections/linear

Connect Linear to Claude Tag so it can file tickets and post status updates. Covers the dedicated account to create, the token fields, and the URL to allow.

Connecting Linear lets Claude file tickets and post status updates from a thread in any channel where the connector is on. Claude connects with its own credential, not a person's.

Pair this connector with the Linear plugin from Anthropic's plugin marketplace so Claude knows how to call the API. This connector calls Linear's HTTP API. It isn't an MCP server or a member's personal claude.ai connector.

## Create the credential in Linear

Create a personal API key from a dedicated Linear seat for Claude, not your own account, so its activity shows under that seat in Linear's audit log.

Scope the key to specific Linear teams when you create it; the only place to limit which projects Claude can write to is in Linear itself. The key starts with `lin_api_`.

Linear's own guide for creating the credential is at [linear.app](https://linear.app/developers/graphql#personal-api-keys).

## Add the connector

Go to [**Organization settings > Claude Tag > Claude's connectors**](https://claude.ai/admin-settings/claude-tag?access=connectors), click **Add**, and select **Linear**. Fill in these fields in the connect form.

| Field | Value |
| :- | :- |
| Claude's API key | The API key from Linear |
| Allowed websites | `api.linear.app` (preset) |

If the connect form offers to include the Linear plugin, leave that box selected; otherwise add the plugin on the [**Skills and plugins**](https://claude.ai/admin-settings/claude-tag?access=plugins) tab. The first credential you add for a service from the **Claude's connectors** tab is on in every workspace and channel as soon as you save it. To give it narrower reach, see [where a new connector applies](/docs/claude-tag/admins/add-connections#add-a-connection) before you save the connector. Click **Connect** to save the connector.

The Agent Proxy injects the credential at the network boundary, outside the sandbox. See [how Agent Proxy works](/docs/claude-tag/concepts/agent-identity#agent-proxy).

## Verify the connection

In a channel where the connector is on, in a new thread:

```text wrap theme={null}
@Claude what can you access from this channel?
```

Linear appears in the list once the connector is live. New threads pick up the connector on their own; in an existing thread, ask Claude to use the service by name.

## Related resources

* [What this connection adds](/docs/claude-tag/users/use-cases/create-artifacts): the issue tracking use cases
* [Give Claude access](/docs/claude-tag/admins/add-connections): the full credential-type and allowed-hosts reference