# Connect Notion
Source: https://claude.com/docs/claude-tag/admins/connections/notion

Connect Notion to Claude Tag so it can read and search your Notion workspace. Covers the dedicated account to create, the token fields, and the URL to allow.

Connecting Notion lets Claude ground answers in your Notion workspace in any channel where the connector is on. Claude connects with its own credential, not a person's.

Pair this connector with the Notion plugin from Anthropic's plugin marketplace so Claude knows how to call the API. This connector calls Notion's HTTP API. It isn't an MCP server or a member's personal claude.ai connector.

## Create the credential in Notion

Create an internal integration in Notion and share the specific pages or databases Claude should read with that integration. Nothing is reachable until shared.

Notion's own guide for creating the credential is at [developers.notion.com](https://developers.notion.com/docs/create-a-notion-integration).

## Add the connector

Go to [**Organization settings > Claude Tag > Claude's connectors**](https://claude.ai/admin-settings/claude-tag?access=connectors), click **Add**, and select **Notion**. Fill in these fields in the connect form.

| Field | Value |
| :- | :- |
| Claude's integration secret | The internal integration secret from Notion |
| Allowed websites | `api.notion.com` (preset) |

If the connect form offers to include the Notion plugin, leave that box selected; otherwise add the plugin on the [**Skills and plugins**](https://claude.ai/admin-settings/claude-tag?access=plugins) tab. The first credential you add for a service from the **Claude's connectors** tab is on in every workspace and channel as soon as you save it. To give it narrower reach, see [where a new connector applies](/docs/claude-tag/admins/add-connections#add-a-connection) before you save the connector. Click **Connect** to save the connector.

The Agent Proxy injects the credential at the network boundary, outside the sandbox. See [how Agent Proxy works](/docs/claude-tag/concepts/agent-identity#agent-proxy).

## Verify the connection

In a channel where the connector is on, in a new thread:

```text wrap theme={null}
@Claude what can you access from this channel?
```

Notion appears in the list once the connector is live. New threads pick up the connector on their own; in an existing thread, ask Claude to use the service by name.

## Related resources

* [What this connection adds](/docs/claude-tag/users/use-cases/find-answers): the knowledge and docs use cases
* [Give Claude access](/docs/claude-tag/admins/add-connections): the full credential-type and allowed-hosts reference