# Per-service connection guides
Source: https://claude.com/docs/claude-tag/admins/connections/overview

Step-by-step setup for each tool Claude Tag can connect to. Each guide covers the dedicated account to create, the credential to enter, and the URL to allow.

Each guide covers one service: how to create the credential as a dedicated identity, what to paste into the connect form, and the **Allowed websites** value. For the model behind connectors (credential types, Agent Proxy, allowed websites, bundles), see [Give Claude access](/docs/claude-tag/admins/add-connections).

> [!WARNING]
>
> Always connect a dedicated account for Claude (for example, `claude@yourcompany.example.com`), not your personal login. Anyone in a channel where the connector applies can use it through Claude, so whatever this account can reach is available to every member of those channels. See [Create a dedicated account per service](/docs/claude-tag/admins/add-connections#create-a-dedicated-account-per-service). Before you add a connector, see [where a new connector applies](/docs/claude-tag/admins/add-connections#where-a-new-connector-applies).

| Service | Category | Guide |
| :- | :- | :- |
| Datadog | Monitoring | [Connect Datadog](/docs/claude-tag/admins/connections/datadog) |
| Sentry | Monitoring | [Connect Sentry](/docs/claude-tag/admins/connections/sentry) |
| PagerDuty | Monitoring | [Connect PagerDuty](/docs/claude-tag/admins/connections/pagerduty) |
| Linear | Issue tracking | [Connect Linear](/docs/claude-tag/admins/connections/linear) |
| Asana | Issue tracking | [Connect Asana](/docs/claude-tag/admins/connections/asana) |
| Jira and Confluence | Issue tracking | [Connect Jira and Confluence](/docs/claude-tag/admins/connections/atlassian) |
| Notion | Knowledge and docs | [Connect Notion](/docs/claude-tag/admins/connections/notion) |
| Google (Drive, Calendar, Gmail) | Knowledge and docs | [Connect Google](/docs/claude-tag/admins/connections/google) |
| HubSpot | Go-to-market | [Connect HubSpot](/docs/claude-tag/admins/connections/hubspot) |
| Salesforce | Go-to-market | [Connect Salesforce](/docs/claude-tag/admins/connections/salesforce) |
| Gong | Go-to-market | [Connect Gong](/docs/claude-tag/admins/connections/gong) |
| GitLab | Code | [Connect GitLab](/docs/claude-tag/admins/connections/gitlab) |
| BigQuery (custom) | Data warehouse | [Connect BigQuery](/docs/claude-tag/admins/connections/bigquery) |
| Snowflake | Data warehouse | [Connect Snowflake](/docs/claude-tag/admins/connections/snowflake) |
| Amplitude | Product analytics | [Connect Amplitude](/docs/claude-tag/admins/connections/amplitude) |
| Stripe | Billing | [Connect Stripe](/docs/claude-tag/admins/connections/stripe) |
| Vercel | Deployments | [Connect Vercel](/docs/claude-tag/admins/connections/vercel) |

GitHub is managed through the Claude GitHub App rather than a credential; see [Configure GitHub access](/docs/claude-tag/admins/configure-github).

Services marked (custom) aren't in the **Add a connector** list. Add them with **Custom connector** following their guide.

## Connect a service that has no guide

You can add any app that has an API as a custom connector or a custom MCP server, including services this page has no guide for. See [Connect a custom service](/docs/claude-tag/admins/connections/custom) for the credential types and form fields.

## When a connector fails after setup

If Claude says it can't reach a service you connected, start with the checks at the top of [Troubleshoot Claude Tag setup](/docs/claude-tag/admins/troubleshooting). Open the channel's page from the **Channels** tab under **Claude's access** and confirm the connector is listed in its **Claude's access** table. Then rerun the test in a new thread.

Two entries on the troubleshooting page cover connector failures directly:

* [A connection works in one channel but not another](/docs/claude-tag/admins/troubleshooting#a-connection-works-in-one-channel-but-not-another): the connector, or the bundle that holds it, likely doesn't apply to the failing channel
* [I hit an authentication error and couldn't finish this turn](/docs/claude-tag/admins/troubleshooting#i-hit-an-authentication-error-and-couldn%E2%80%99t-finish-this-turn): Claude posts that message when its own request fails an authentication check. A connected service's failing credential surfaces as a tool error inside Claude's reply instead