# Connect PagerDuty
Source: https://claude.com/docs/claude-tag/admins/connections/pagerduty

Connect PagerDuty to Claude Tag so it can read incidents and on-call schedules. Covers the dedicated account to create, the token fields, and the URL to allow.

Connecting PagerDuty lets Claude read incidents and on-call schedules during incident work in any channel where the connector is on. Claude connects with its own credential, not a person's.

Pair this connector with the PagerDuty plugin from Anthropic's plugin marketplace so Claude knows how to call the API. This connector calls PagerDuty's HTTP API. It isn't an MCP server or a member's personal claude.ai connector.

## Create the credential in PagerDuty

Generate a general-access read-only API key. A read-write key lets Claude acknowledge and resolve incidents. If you use one, [turn the connector on only in a private incident channel](/docs/claude-tag/admins/add-connections#add-a-connection).

Creating a general-access key requires the PagerDuty Admin or Account Owner role; non-admins only see User Token keys, which also work but inherit that user's permissions.

PagerDuty's own guide for creating the credential is at [support.pagerduty.com](https://support.pagerduty.com/main/docs/api-access-keys#generate-a-general-access-rest-api-key).

## Add the connector

Go to [**Organization settings > Claude Tag > Claude's connectors**](https://claude.ai/admin-settings/claude-tag?access=connectors), click **Add**, and select **PagerDuty**. Fill in these fields in the connect form.

| Field | Value |
| :- | :- |
| Claude's API key | The api key from PagerDuty |
| Allowed websites | `api.pagerduty.com` (preset) |

PagerDuty accounts on the EU service region use `api.eu.pagerduty.com` instead.

If the connect form offers to include the PagerDuty plugin, leave that box selected; otherwise add the plugin on the [**Skills and plugins**](https://claude.ai/admin-settings/claude-tag?access=plugins) tab. The first credential you add for a service from the **Claude's connectors** tab is on in every workspace and channel as soon as you save it. To give it narrower reach, see [where a new connector applies](/docs/claude-tag/admins/add-connections#add-a-connection) before you save the connector. Click **Connect** to save the connector.

The Agent Proxy injects the credential at the network boundary, outside the sandbox. See [how Agent Proxy works](/docs/claude-tag/concepts/agent-identity#agent-proxy).

## Verify the connection

In a channel where the connector is on, in a new thread:

```text wrap theme={null}
@Claude what can you access from this channel?
```

PagerDuty appears in the list once the connector is live. New threads pick up the connector on their own; in an existing thread, ask Claude to use the service by name.

## Related resources

* [What this connection adds](/docs/claude-tag/users/use-cases/watch-monitors): the monitoring use cases
* [Give Claude access](/docs/claude-tag/admins/add-connections): the full credential-type and allowed-hosts reference