# Connect Salesforce
Source: https://claude.com/docs/claude-tag/admins/connections/salesforce

Connect Salesforce to Claude Tag so it can read and update CRM records. Covers the connected app to create, the client credential fields, and the host to allow.

Connecting Salesforce lets Claude read accounts, contacts, opportunities, and cases (and write, if you grant it) in any channel where the connector is on. Claude connects with its own credential, not a person's. The connector uses the OAuth 2.0 client credentials flow.

## Create the credential in Salesforce

Create a connected app (or External Client App) with the client credentials flow enabled, and set a dedicated integration user as the app's run-as user. Salesforce's guide is [Configure a Connected App for the OAuth 2.0 Client Credentials Flow](https://help.salesforce.com/s/articleView?id=xcloud.remoteaccess_oauth_client_credentials_flow.htm\&type=5).

You'll need from Salesforce:

* The app's **Consumer Key** (the client ID), from its **Settings** tab
* The app's **Consumer Secret** (the client secret)
* Your org's My Domain host (for example `yourcompany.my.salesforce.com`)

Assign the integration user a Permission Set scoped to the objects and fields Claude should reach. Read-only is the recommended starting point.

## Add the connector

Go to [**Organization settings > Claude Tag > Claude's connectors**](https://claude.ai/admin-settings/claude-tag?access=connectors), click **Add**, and select **Salesforce**. Fill in these fields in the connect form.

| Field | Value |
| :- | :- |
| Client ID | The app's Consumer Key |
| Client secret | The app's Consumer Secret |
| Token URL | Your org's token endpoint, `https://yourcompany.my.salesforce.com/services/oauth2/token` |
| Scopes (optional) | On the **Advanced** tab. Leave empty unless your app requires specific scopes |
| Allowed websites | Your org's host, for example `yourcompany.my.salesforce.com` |

The first credential you add for a service from the **Claude's connectors** tab is on in every workspace and channel as soon as you save it. To give it narrower reach, see [where a new connector applies](/docs/claude-tag/admins/add-connections#add-a-connection) before you save the connector. The **Allowed websites** field shows an example host that can't resolve. Enter your org's host there, then click **Connect** to save the connector.

To change the host later, go to [**Organization settings > Claude Tag > Claude's connectors**](https://claude.ai/admin-settings/claude-tag?access=connectors), click **Salesforce**, open the menu on the credential's row in the **Access from** table, and click **Edit**. In the **Edit connection** dialog, the **Allowed websites** setting is labeled **Allowed hosts**. Change the host there and click **Save**.

The Agent Proxy injects the credential at the network boundary, outside the sandbox. See [how Agent Proxy works](/docs/claude-tag/concepts/agent-identity#agent-proxy).

## Verify the connection

In a channel where the connector is on, in a new thread:

```text wrap theme={null}
@Claude list the five most recently modified Opportunities in Salesforce.
```

Check the integration user's login history in Salesforce Setup to confirm the call landed under that user.

## Related resources

* [Pull deal and account state](/docs/claude-tag/users/use-cases/pull-deal-state): what this connection adds