# Connect Sentry
Source: https://claude.com/docs/claude-tag/admins/connections/sentry

Connect Sentry to Claude Tag so it can pull errors and stack traces into threads. Covers the dedicated account to create, the token fields, and the URL to allow.

Connecting Sentry lets Claude pull errors and stack traces into incident threads in any channel where the connector is on. Claude connects with its own credential, not a person's.

Pair this connector with the Sentry plugin from Anthropic's plugin marketplace so Claude knows how to call the API. This connector calls Sentry's HTTP API. It isn't an MCP server or a member's personal claude.ai connector.

## Create the credential in Sentry

Create an internal-integration token in Sentry (Settings → Developer Settings → Internal Integrations) rather than a user auth token; scope it to the projects Claude should read.

Prefer an internal-integration token over a user auth token so access is not tied to a person.

Sentry's own guide for creating the credential is at [docs.sentry.io](https://docs.sentry.io/integrations/integration-platform/internal-integration/).

## Add the connector

Go to [**Organization settings > Claude Tag > Claude's connectors**](https://claude.ai/admin-settings/claude-tag?access=connectors), click **Add**, and select **Sentry**. Fill in these fields in the connect form.

| Field | Value |
| :- | :- |
| Claude's auth token | The api key from Sentry |
| Allowed websites | `sentry.io` (preset) |

Self-hosted Sentry uses your own hostname instead of `sentry.io`.

If the connect form offers to include the Sentry plugin, leave that box selected; otherwise add the plugin on the [**Skills and plugins**](https://claude.ai/admin-settings/claude-tag?access=plugins) tab. The first credential you add for a service from the **Claude's connectors** tab is on in every workspace and channel as soon as you save it. To give it narrower reach, see [where a new connector applies](/docs/claude-tag/admins/add-connections#add-a-connection) before you save the connector. Click **Connect** to save the connector.

The Agent Proxy injects the credential at the network boundary, outside the sandbox. See [how Agent Proxy works](/docs/claude-tag/concepts/agent-identity#agent-proxy).

## Verify the connection

In a channel where the connector is on, in a new thread:

```text wrap theme={null}
@Claude what can you access from this channel?
```

Sentry appears in the list once the connector is live. New threads pick up the connector on their own; in an existing thread, ask Claude to use the service by name.

## Related resources

* [What this connection adds](/docs/claude-tag/users/use-cases/watch-monitors): the monitoring use cases
* [Give Claude access](/docs/claude-tag/admins/add-connections): the full credential-type and allowed-hosts reference