# Connect Snowflake
Source: https://claude.com/docs/claude-tag/admins/connections/snowflake

Connect Snowflake to Claude Tag so it can run read-only queries on your warehouse. Covers the dedicated user to create, the access token field, and the host to allow.

Connecting Snowflake lets Claude run queries against your warehouse in any channel where the connector is on. Claude connects with its own credential, not a person's.

This connector calls Snowflake's HTTP API, and it's separate from members' personal claude.ai connectors.

## Create the credential in Snowflake

Create a dedicated Snowflake user for the agent with a read-only role scoped to the databases and schemas Claude should query. In Snowsight (Snowflake's web interface), under **Governance & security** and then **Users & roles**, generate a programmatic access token for that user. Tokens expire after 15 days by default, so plan to rotate the credential.

Snowflake's guide for programmatic access tokens is at [docs.snowflake.com](https://docs.snowflake.com/en/user-guide/programmatic-access-tokens). The connector authenticates with this token; key-pair authentication isn't supported.

## Add the connector

Go to [**Organization settings > Claude Tag > Claude's connectors**](https://claude.ai/admin-settings/claude-tag?access=connectors), click **Add**, and select **Snowflake**. Fill in these fields in the connect form.

| Field | Value |
| :- | :- |
| Claude's programmatic access token | The programmatic access token from Snowflake |
| Allowed websites | Your account's host, for example `yourorg-youraccount.snowflakecomputing.com` |

The first credential you add for a service from the **Claude's connectors** tab is on in every workspace and channel as soon as you save it. To give it narrower reach, see [where a new connector applies](/docs/claude-tag/admins/add-connections#add-a-connection) before you save the connector. The **Allowed websites** field shows `*.snowflakecomputing.com` only as a hint, and a wildcard under `snowflakecomputing.com` can't be saved. Enter your account's host there, then click **Connect** to save the connector.

To change the host later, go to [**Organization settings > Claude Tag > Claude's connectors**](https://claude.ai/admin-settings/claude-tag?access=connectors), click **Snowflake**, open the menu on the credential's row in the **Access from** table, and click **Edit**. In the **Edit connection** dialog, the **Allowed websites** setting is labeled **Allowed hosts**. Change the host there and click **Save**.

The Agent Proxy injects the credential at the network boundary, outside the sandbox. See [how Agent Proxy works](/docs/claude-tag/concepts/agent-identity#agent-proxy).

## Verify the connection

In a channel where the connector is on, in a new thread:

```text wrap theme={null}
@Claude what can you access from this channel?
```

Snowflake appears in the list once the connector is live. New threads pick up the connector on their own; in an existing thread, ask Claude to use the service by name.

## Related resources

* [What this connection adds](/docs/claude-tag/users/use-cases/answer-data-questions): warehouse questions answered with charts in the thread
* [Give Claude access](/docs/claude-tag/admins/add-connections): the full credential-type and allowed-hosts reference