# Connect Stripe
Source: https://claude.com/docs/claude-tag/admins/connections/stripe

Connect Stripe to Claude Tag so it can answer billing and subscription questions. Covers the dedicated account to create, the key fields, and the URL to allow.

Connecting Stripe lets Claude answer billing and subscription questions in any channel where the connector is on. Claude connects with its own credential, not a person's.

Pair this connector with the Stripe plugin from Anthropic's plugin marketplace so Claude knows how to call the API. Add the plugin on the [**Skills and plugins**](https://claude.ai/admin-settings/claude-tag?access=plugins) tab. This connector calls Stripe's HTTP API. It isn't an MCP server or a member's personal claude.ai connector.

## Create the credential in Stripe

Use a restricted key with read-only resource permissions, not your account's full secret key. Consider connecting test mode first.

Stripe's own guide for creating the credential is at [docs.stripe.com](https://docs.stripe.com/keys).

## Add the connector

Go to [**Organization settings > Claude Tag > Claude's connectors**](https://claude.ai/admin-settings/claude-tag?access=connectors), click **Add**, and select **Stripe**. Fill in these fields in the connect form.

| Field | Value |
| :- | :- |
| Claude's secret key | The secret key from Stripe |
| Allowed websites | `api.stripe.com` (preset) |

The field labeled Claude's secret key accepts a restricted key; the label is the field name, not a key-type constraint.

The first credential you add for a service from the **Claude's connectors** tab is on in every workspace and channel as soon as you save it. To give it narrower reach, see [where a new connector applies](/docs/claude-tag/admins/add-connections#add-a-connection) before you save the connector. Click **Connect** to save the connector.

The Agent Proxy injects the credential at the network boundary, outside the sandbox. See [how Agent Proxy works](/docs/claude-tag/concepts/agent-identity#agent-proxy).

## Verify the connection

In a channel where the connector is on, in a new thread:

```text wrap theme={null}
@Claude what can you access from this channel?
```

Stripe appears in the list once the connector is live. New threads pick up the connector on their own; in an existing thread, ask Claude to use the service by name.

## Related resources

* [Give Claude access](/docs/claude-tag/admins/add-connections): the full credential-type and allowed-hosts reference