# Connect Vercel
Source: https://claude.com/docs/claude-tag/admins/connections/vercel

Connect Vercel to Claude Tag so it can check deployment status and logs. Covers the dedicated account to create, the token fields, and the URL to allow.

Connecting Vercel lets Claude check deployment status and logs in any channel where the connector is on. Claude connects with its own credential, not a person's.

Pair this connector with the Vercel plugin from Anthropic's plugin marketplace so Claude knows how to call the API. Add the plugin on the [**Skills and plugins**](https://claude.ai/admin-settings/claude-tag?access=plugins) tab. This connector calls Vercel's HTTP API. It isn't an MCP server or a member's personal claude.ai connector.

## Create the credential in Vercel

Create the token from a dedicated team member seat, scoped to the team rather than your personal account.

Vercel's own guide for creating the credential is at [vercel.com](https://vercel.com/kb/guide/how-do-i-use-a-vercel-api-access-token).

## Add the connector

Go to [**Organization settings > Claude Tag > Claude's connectors**](https://claude.ai/admin-settings/claude-tag?access=connectors), click **Add**, and select **Vercel**. Fill in these fields in the connect form.

| Field | Value |
| :- | :- |
| Claude's access token | The access token from Vercel |
| Allowed websites | `api.vercel.com` (preset) |

The first credential you add for a service from the **Claude's connectors** tab is on in every workspace and channel as soon as you save it. To give it narrower reach, see [where a new connector applies](/docs/claude-tag/admins/add-connections#add-a-connection) before you save the connector. Click **Connect** to save the connector.

The Agent Proxy injects the credential at the network boundary, outside the sandbox. See [how Agent Proxy works](/docs/claude-tag/concepts/agent-identity#agent-proxy).

## Verify the connection

In a channel where the connector is on, in a new thread:

```text wrap theme={null}
@Claude what can you access from this channel?
```

Vercel appears in the list once the connector is live. New threads pick up the connector on their own; in an existing thread, ask Claude to use the service by name.

## Related resources

* [Give Claude access](/docs/claude-tag/admins/add-connections): the full credential-type and allowed-hosts reference